---
name: audit-support
description: Support SOX 404 compliance with control testing methodology, sample selection, and documentation standards. Use when generating testing workpapers, selecting audit samples, classifying control deficiencies, or preparing for internal or external audits.
user-invocable: false
---

# Audit Support

**Important**: This skill assists with SOX compliance workflows but does not provide audit or legal advice. All testing workpapers and assessments should be reviewed by qualified financial professionals. While "significance" and "materiality" are context-specific concepts that are ultimately assessed by auditors, this skill is intended to assist professionals in the creation and evaluation of effective internal controls and documentation for audits.

SOX 404 control testing methodology, sample selection approaches, testing documentation standards, control deficiency classification, and common control types.

## SOX 404 Control Testing Methodology

### Overview

SOX Section 404 requires management to assess the effectiveness of internal controls over financial reporting (ICFR). This involves:

1. **Scoping:** Identify significant accounts and relevant assertions
2. **Risk assessment:** Evaluate the risk of material misstatement for each significant account
3. **Control identification:** Document the controls that address each risk
4. **Testing:** Test the design and operating effectiveness of key controls
5. **Evaluation:** Assess whether any deficiencies exist and their severity
6. **Reporting:** Document the assessment and any material weaknesses

### Scoping Significant Accounts

An account is significant if there is more than a remote likelihood that it could contain a misstatement that is material (individually or in aggregate).

**Quantitative factors:**
- Account balance exceeds materiality threshold (typically 3-5% of a key benchmark)
- Transaction volume is high, increasing the risk of error
- Account is subject to significant estimates or judgment

**Qualitative factors:**
- Account involves complex accounting (revenue recognition, derivatives, pensions)
- Account is susceptible to fraud (cash, revenue, related-party transactions)
- Account has had prior misstatements or audit adjustments
- Account involves significant management judgment or estimates
- New account or significantly changed process

### Relevant Assertions by Account Type

| Account Type | Key Assertions |
|-------------|---------------|
| Revenue | Occurrence, Completeness, Accuracy, Cut-off |
| Accounts Receivable | Existence, Valuation (allowance), Rights |
| Inventory | Existence, Valuation, Completeness |
| Fixed Assets | Existence, Valuation, Completeness, Rights |
| Accounts Payable | Completeness, Accuracy, Existence |
| Accrued Liabilities | Completeness, Valuation, Accuracy |
| Equity | Completeness, Accuracy, Presentation |
| Financial Close/Reporting | Presentation, Accuracy, Completeness |

### Design Effectiveness vs Operating Effectiveness

**Design effectiveness:** Is the control properly designed to prevent or detect a material misstatement in the relevant assertion?
- Evaluated through walkthroughs (trace a transaction end-to-end through the process)
- Confirm the control is placed at the right point in the process
- Confirm the control addresses the identified risk
- Performed at least annually, or when processes change

**Operating effectiveness:** Did the control actually operate as designed throughout the testing period?
- Evaluated through testing (inspection, observation, re-performance, inquiry)
- Requires sufficient sample sizes to support a conclusion
- Must cover the full period of reliance

## Sample Selection Approaches

### Random Selection

**When to use:** Default method for transaction-level controls with large populations.

**Method:**
1. Define the population (all transactions subject to the control during the period)
2. Number each item in the population sequentially
3. Use a random number generator to select sample items
4. Ensure no bias in selection (all items have equal probability)

**Advantages:** Statistically valid, defensible, no selection bias
**Disadvantages:** May miss high-risk items, requires complete population listing

### Targeted (Judgmental) Selection

**When to use:** Supplement to random selection for risk-based testing; primary method when population is small or highly varied.

**Method:**
1. Identify items with specific risk characteristics:
   - High dollar amount (above a defined threshold)
   - Unusual or non-standard transactions
   - Period-end transactions (cut-off risk)
   - Related-party transactions
   - Manual or override transactions
   - New vendor/customer transactions
2. Select items matching risk criteria
3. Document rationale for each targeted selection

**Advantages:** Focuses on highest-risk items, efficient use of testing effort
**Disadvantages:** Not statistically representative, may over-represent certain risks

### Haphazard Selection

**When to use:** When random selection is impractical (no sequential population listing) and population is relatively homogeneous.

**Method:**
1. Select items without any specific pattern or bias
2. Ensure selections are spread across the full population period
3. Avoid unconscious bias (don't always pick items at the top, round numbers, etc.)

**Advantages:** Simple, no technology required
**Disadvantages:** Not statistically valid, susceptible to unconscious bias

### Systematic Selection

**When to use:** When population is sequential and you want even coverage across the period.

**Method:**
1. Calculate the sampling interval: Population size / Sample size
2. Select a random starting point within the first interval
3. Select every Nth item from the starting point

**Example:** Population of 1,000, sample of 25 → interval of 40. Random start: item 17. Select items 17, 57, 97, 137, ...

**Advantages:** Even coverage across population, simple to execute
**Disadvantages:** Periodic patterns in the population could bias results

### Sample Size Guidance

| Control Frequency | Expected Population | Low Risk Sample | Moderate Risk Sample | High Risk Sample |
|------------------|--------------------|-----------------|--------------------|-----------------|
| Annual | 1 | 1 | 1 | 1 |
| Quarterly | 4 | 2 | 2 | 3 |
| Monthly | 12 | 2 | 3 | 4 |
| Weekly | 52 | 5 | 8 | 15 |
| Daily | ~250 | 20 | 30 | 40 |
| Per-transaction (small pop.) | < 250 | 20 | 30 | 40 |
| Per-transaction (large pop.) | 250+ | 25 | 40 | 60 |

**Factors increasing sample size:**
- Higher inherent risk in the account/process
- Control is the sole control addressing a significant risk (no redundancy)
- Prior period control deficiency identified
- New control (not tested in prior periods)
- External auditor reliance on management testing

## Testing Documentation Standards

### Workpaper Requirements

Every control test should be documented with:

1. **Control identification:**
   - Control number/ID
   - Control description (what is done, by whom, how often)
   - Control type (manual, automated, IT-dependent manual)
   - Control frequency
   - Risk and assertion addressed

2. **Test design:**
   - Test objective (what you are trying to determine)
   - Test procedures (step-by-step instructions)
   - Expected evidence (what you expect to see if the control is effective)
   - Sample selection methodology and rationale

3. **Test execution:**
   - Population description and size
   - Sample selection details (method, items selected)
   - Results for each sample item (pass/fail with specific evidence examined)
   - Exceptions noted with full description

4. **Conclusion:**
   - Overall assessment (effective / deficiency / significant deficiency / material weakness)
   - Basis for conclusion
   - Impact assessment for any exceptions
   - Compensating controls considered (if applicable)

5. **Sign-off:**
   - Tester name and date
   - Reviewer name and date

### Evidence Standards

**Sufficient evidence includes:**
- Screenshots showing system-enforced controls
- Signed/initialed approval documents
- Email approvals with identifiable approver and date
- System audit logs showing who performed the action and when
- Re-performed calculations with matching results
- Observation notes (with date, location, observer)

**Insufficient evidence:**
- Verbal confirmations alone (must be corroborated)
- Undated documents
- Evidence without identifiable performer/approver
- Generic system reports without date/time stamps
- "Per discussion with [name]" without corroborating documentation

### Working Paper Organization

Organize testing files by control area:

```
SOX Testing/
├── [Year]/
│   ├── Scoping and Risk Assessment/
│   ├── Revenue Cycle/
│   │   ├── Control Matrix
│   │   ├── Walkthrough Documentation
│   │   ├── Test Workpapers (one per control)
│   │   └── Supporting Evidence
│   ├── Procure to Pay/
│   ├── Payroll/
│   ├── Financial Close/
│   ├── Treasury/
│   ├── Fixed Assets/
│   ├── IT General Controls/
│   ├── Entity Level Controls/
│   └── Summary and Conclusions/
│       ├── Deficiency Evaluation
│       └── Management Assessment
```

## Control Deficiency Classification

### Deficiency

A deficiency in internal control exists when the design or operation of a control does not allow management or employees, in the normal course of performing their assigned functions, to prevent or detect misstatements on a timely basis.

**Evaluation factors:**
- What is the likelihood that the control failure could result in a misstatement?
- What is the magnitude of the potential misstatement?
- Is there a compensating control that mitigates the deficiency?

### Significant Deficiency

A deficiency, or combination of deficiencies, that is less severe than a material weakness yet important enough to merit attention by those charged with governance.

**Indicators:**
- The deficiency could result in a misstatement that is more than inconsequential but less than material
- There is more than a remote (but less than reasonably possible) likelihood of a material misstatement
- The control is a key control and the deficiency is not fully mitigated by compensating controls
- Combination of individually minor deficiencies that together represent a significant concern

### Material Weakness

A deficiency, or combination of deficiencies, such that there is a reasonable possibility that a material misstatement of the financial statements will not be prevented or detected on a timely basis.

**Indicators:**
- Identification of fraud by senior management (any magnitude)
- Restatement of previously issued financial statements to correct a material error
- Identification by the auditor of a material misstatement that would not have been detected by the company's controls
- Ineffective oversight of financial reporting by the audit committee
- Deficiency in a pervasive control (entity-level, IT general control) affecting multiple processes

### Deficiency Aggregation

Individual deficiencies that are not significant individually may be significant in combination:

1. Identify all deficiencies in the same process or affecting the same assertion
2. Evaluate whether the combined effect could result in a material misstatement
3. Consider whether deficiencies in compensating controls exacerbate other deficiencies
4. Document the aggregation analysis and conclusion

### Remediation

For each identified deficiency:

1. **Root cause analysis:** Why did the control fail? (design gap, execution failure, staffing, training, system issue)
2. **Remediation plan:** Specific actions to fix the control (redesign, additional training, system enhancement, added review)
3. **Timeline:** Target date for remediation completion
4. **Owner:** Person responsible for implementing the remediation
5. **Validation:** How and when the remediated control will be re-tested to confirm effectiveness

## Common Control Types

### IT General Controls (ITGCs)

Controls over the IT environment that support the reliable functioning of application controls and automated processes.

**Access Controls:**
- User access provisioning (new access requests require approval)
- User access de-provisioning (terminated users removed timely)
- Privileged access management (admin/superuser access restricted and monitored)
- Periodic access reviews (user access recertified on a defined schedule)
- Password policies (complexity, rotation, lockout)
- Segregation of duties enforcement (conflicting access prevented)

**Change Management:**
- Change requests documented and approved before implementation
- Changes tested in a non-production environment before promotion
- Separation of development and production environments
- Emergency change procedures (documented, approved post-implementation)
- Change review and post-implementation validation

**IT Operations:**
- Batch job monitoring and exception handling
- Backup and recovery procedures (regular backups, tested restores)
- System availability and performance monitoring
- Incident management and escalation procedures
- Disaster recovery planning and testing

### Manual Controls

Controls performed by people using judgment, typically involving review and approval.

**Examples:**
- Management review of financial statements and key metrics
- Supervisory approval of journal entries above a threshold
- Three-way match verification (PO, receipt, invoice)
- Account reconciliation preparation and review
- Physical inventory observation and count
- Vendor master data change approval
- Customer credit approval

**Key attributes to test:**
- Was the control performed by the right person (proper authority)?
- Was it performed timely (within the required timeframe)?
- Is there evidence of the review (signature, initials, email, system log)?
- Did the reviewer have sufficient information to perform an effective review?
- Were exceptions identified and appropriately addressed?

### Automated Controls

Controls enforced by IT systems without human intervention.

**Examples:**
- System-enforced approval workflows (cannot proceed without required approvals)
- Three-way match automation (system blocks payment if PO/receipt/invoice don't match)
- Duplicate payment detection (system flags or blocks duplicate invoices)
- Credit limit enforcement (system prevents orders exceeding credit limit)
- Automated calculations (depreciation, amortization, interest, tax)
- System-enforced segregation of duties (conflicting roles prevented)
- Input validation controls (required fields, format checks, range checks)
- Automated reconciliation matching

**Testing approach:**
- Test design: Confirm the system configuration enforces the control as intended
- Test operating effectiveness: For automated controls, if the system configuration has not changed, one test of the control is typically sufficient for the period (supplemented by ITGC testing of change management)
- Verify change management ITGCs are effective (if system changed, re-test the control)

### IT-Dependent Manual Controls

Manual controls that rely on the completeness and accuracy of system-generated information.

**Examples:**
- Management review of a system-generated exception report
- Supervisor review of a system-generated aging report to assess reserves
- Reconciliation using system-generated trial balance data
- Approval of transactions identified by a system-generated workflow

**Testing approach:**
- Test the manual control (review, approval, follow-up on exceptions)
- AND test the completeness and accuracy of the underlying report/data (IPE — Information Produced by the Entity)
- IPE testing confirms the data the reviewer relied on was complete and accurate

### Entity-Level Controls

Broad controls that operate at the organizational level and affect multiple processes.

**Examples:**
- Tone at the top / code of conduct
- Risk assessment process
- Audit committee oversight of financial reporting
- Internal audit function and activities
- Fraud risk assessment and anti-fraud programs
- Whistleblower/ethics hotline
- Management monitoring of control effectiveness
- Financial reporting competence (staffing, training, qualifications)
- Period-end financial reporting process (close procedures, GAAP compliance reviews)

**Significance:**
- Entity-level controls can mitigate but typically cannot replace process-level controls
- Ineffective entity-level controls (especially audit committee oversight and tone at the top) are strong indicators of a material weakness
- Effective entity-level controls may reduce the extent of testing needed for process-level controls
