---
name: journal-entry-prep
description: Prepare journal entries with proper debits, credits, and supporting documentation for month-end close. Use when booking accruals, prepaid amortization, fixed asset depreciation, payroll entries, revenue recognition, or any manual journal entry.
user-invocable: false
---

# Journal Entry Preparation

**Important**: This skill assists with journal entry workflows but does not provide financial advice. All entries should be reviewed by qualified financial professionals before posting.

Best practices, standard entry types, documentation requirements, and review workflows for journal entry preparation.

## Standard Accrual Types and Their Entries

### Accounts Payable Accruals

Accrue for goods or services received but not yet invoiced at period end.

**Typical entry:**
- Debit: Expense account (or capitalize if asset-qualifying)
- Credit: Accrued liabilities

**Sources for calculation:**
- Open purchase orders with confirmed receipts
- Contracts with services rendered but unbilled
- Recurring vendor arrangements (utilities, subscriptions, professional services)
- Employee expense reports submitted but not yet processed

**Key considerations:**
- Reverse in the following period (auto-reversal recommended)
- Use consistent estimation methodology period over period
- Document basis for estimates (PO amount, contract terms, historical run-rate)
- Track actual vs accrual to refine future estimates

### Fixed Asset Depreciation

Book periodic depreciation expense for tangible and intangible assets.

**Typical entry:**
- Debit: Depreciation/amortization expense (by department or cost center)
- Credit: Accumulated depreciation/amortization

**Depreciation methods:**
- **Straight-line:** (Cost - Salvage) / Useful life — most common for financial reporting
- **Declining balance:** Accelerated method applying fixed rate to net book value
- **Units of production:** Based on actual usage or output vs total expected

**Key considerations:**
- Run depreciation from the fixed asset register or schedule
- Verify new additions are set up with correct useful life and method
- Check for disposals or impairments requiring write-off
- Ensure consistency between book and tax depreciation tracking

### Prepaid Expense Amortization

Amortize prepaid expenses over their benefit period.

**Typical entry:**
- Debit: Expense account (insurance, software, rent, etc.)
- Credit: Prepaid expense

**Common prepaid categories:**
- Insurance premiums (typically 12-month policies)
- Software licenses and subscriptions
- Prepaid rent (if applicable under lease terms)
- Prepaid maintenance contracts
- Conference and event deposits

**Key considerations:**
- Maintain an amortization schedule with start/end dates and monthly amounts
- Review for any prepaid items that should be fully expensed (immaterial amounts)
- Check for cancelled or terminated contracts requiring accelerated amortization
- Verify new prepaids are added to the schedule promptly

### Payroll Accruals

Accrue compensation and related costs for the period.

**Typical entries:**

*Salary accrual (for pay periods not aligned with month-end):*
- Debit: Salary expense (by department)
- Credit: Accrued payroll

*Bonus accrual:*
- Debit: Bonus expense (by department)
- Credit: Accrued bonus

*Benefits accrual:*
- Debit: Benefits expense
- Credit: Accrued benefits

*Payroll tax accrual:*
- Debit: Payroll tax expense
- Credit: Accrued payroll taxes

**Key considerations:**
- Calculate salary accrual based on working days in the period vs pay period
- Bonus accruals should reflect plan terms (target amounts, performance metrics, payout timing)
- Include employer-side taxes and benefits (FICA, FUTA, health, 401k match)
- Track PTO/vacation accrual liability if required by policy or jurisdiction

### Revenue Recognition

Recognize revenue based on performance obligations and delivery.

**Typical entries:**

*Recognize previously deferred revenue:*
- Debit: Deferred revenue
- Credit: Revenue

*Recognize revenue with new receivable:*
- Debit: Accounts receivable
- Credit: Revenue

*Defer revenue received in advance:*
- Debit: Cash / Accounts receivable
- Credit: Deferred revenue

**Key considerations:**
- Follow ASC 606 five-step framework for contracts with customers
- Identify distinct performance obligations in each contract
- Determine transaction price (including variable consideration)
- Allocate transaction price to performance obligations
- Recognize revenue as/when performance obligations are satisfied
- Maintain contract-level detail for audit support

## Supporting Documentation Requirements

Every journal entry should have:

1. **Entry description/memo:** Clear, specific description of what the entry records and why
2. **Calculation support:** How amounts were derived (formula, schedule, source data reference)
3. **Source documents:** Reference to the underlying transactions or events (PO numbers, invoice numbers, contract references, payroll register)
4. **Period:** The accounting period the entry applies to
5. **Preparer identification:** Who prepared the entry and when
6. **Approval:** Evidence of review and approval per the authorization matrix
7. **Reversal indicator:** Whether the entry auto-reverses and the reversal date

## Review and Approval Workflows

### Typical Approval Matrix

| Entry Type | Amount Threshold | Approver |
|-----------|-----------------|----------|
| Standard recurring | Any amount | Accounting manager |
| Non-recurring / manual | < $50K | Accounting manager |
| Non-recurring / manual | $50K - $250K | Controller |
| Non-recurring / manual | > $250K | CFO / VP Finance |
| Top-side / consolidation | Any amount | Controller or above |
| Out-of-period adjustments | Any amount | Controller or above |

*Note: Thresholds should be set based on your organization's materiality and risk tolerance.*

### Review Checklist

Before approving a journal entry, the reviewer should verify:

- [ ] Debits equal credits (entry is balanced)
- [ ] Correct accounting period (not posting to a closed period)
- [ ] Account codes exist and are appropriate for the transaction
- [ ] Amounts are mathematically accurate and supported by calculations
- [ ] Description is clear, specific, and sufficient for audit purposes
- [ ] Department/cost center/project coding is correct
- [ ] Treatment is consistent with prior periods and accounting policies
- [ ] Auto-reversal is set appropriately (accruals should reverse)
- [ ] Supporting documentation is complete and referenced
- [ ] Entry amount is within the preparer's authority level
- [ ] No duplicate of an existing entry
- [ ] Unusual or large amounts are explained and justified

## Common Errors to Check For

1. **Unbalanced entries:** Debits do not equal credits (system should prevent, but check manual entries)
2. **Wrong period:** Entry posted to an incorrect or already-closed period
3. **Wrong sign:** Debit entered as credit or vice versa
4. **Duplicate entries:** Same transaction recorded twice (check for duplicates before posting)
5. **Wrong account:** Entry posted to incorrect GL account (especially similar account codes)
6. **Missing reversal:** Accrual entry not set to auto-reverse, causing double-counting
7. **Stale accruals:** Recurring accruals not updated for changed circumstances
8. **Round-number estimates:** Suspiciously round amounts that may not reflect actual calculations
9. **Incorrect FX rates:** Foreign currency entries using wrong exchange rate or date
10. **Missing intercompany elimination:** Entries between entities without corresponding elimination
11. **Capitalization errors:** Expenses that should be capitalized, or capitalized items that should be expensed
12. **Cut-off errors:** Transactions recorded in the wrong period based on delivery or service date
