---
name: reconciliation
description: Reconcile accounts by comparing GL balances to subledgers, bank statements, or third-party data. Use when performing bank reconciliations, GL-to-subledger recs, intercompany reconciliations, or identifying and categorizing reconciling items.
argument-hint: "<account> [period]"
---

# Reconciliation

**Important**: This skill assists with reconciliation workflows but does not provide financial advice. All reconciliations should be reviewed by qualified financial professionals before sign-off.

Methodology and best practices for account reconciliation, including GL-to-subledger, bank reconciliations, and intercompany. Covers reconciling item categorization, aging analysis, and escalation.

## Reconciliation Types

### GL to Subledger Reconciliation

Compare the general ledger control account balance to the detailed subledger balance.

**Common accounts:**
- Accounts receivable (GL control vs AR subledger aging)
- Accounts payable (GL control vs AP subledger aging)
- Fixed assets (GL control vs fixed asset register)
- Inventory (GL control vs inventory valuation report)
- Prepaid expenses (GL control vs prepaid amortization schedule)
- Accrued liabilities (GL control vs accrual detail schedules)

**Process:**
1. Pull GL balance for the control account as of period end
2. Pull subledger trial balance or detail report as of the same date
3. Compare totals — they should match if posting is real-time
4. Investigate any differences (timing of posting, manual entries not reflected, interface errors)

**Common causes of differences:**
- Manual journal entries posted to the control account but not reflected in the subledger
- Subledger transactions not yet interfaced to the GL
- Timing differences in batch posting
- Reclassification entries in the GL without subledger adjustment
- System interface errors or failed postings

### Bank Reconciliation

Compare the GL cash balance to the bank statement balance.

**Process:**
1. Obtain the bank statement balance as of period end
2. Pull the GL cash account balance as of the same date
3. Identify outstanding checks (issued but not cleared at the bank)
4. Identify deposits in transit (recorded in GL but not yet credited by bank)
5. Identify bank charges, interest, or adjustments not yet recorded in GL
6. Reconcile both sides to an adjusted balance

**Standard format:**

```
Balance per bank statement:         $XX,XXX
Add: Deposits in transit            $X,XXX
Less: Outstanding checks           ($X,XXX)
Add/Less: Bank errors               $X,XXX
Adjusted bank balance:              $XX,XXX

Balance per general ledger:         $XX,XXX
Add: Interest/credits not recorded  $X,XXX
Less: Bank fees not recorded       ($X,XXX)
Add/Less: GL errors                 $X,XXX
Adjusted GL balance:                $XX,XXX

Difference:                         $0.00
```

### Intercompany Reconciliation

Reconcile balances between related entities to ensure they net to zero on consolidation.

**Process:**
1. Pull intercompany receivable/payable balances for each entity pair
2. Compare Entity A's receivable from Entity B to Entity B's payable to Entity A
3. Identify and resolve differences
4. Confirm all intercompany transactions have been recorded on both sides
5. Verify elimination entries are correct for consolidation

**Common causes of differences:**
- Transactions recorded by one entity but not the other (timing)
- Different FX rates used by each entity
- Misclassification (intercompany vs third-party)
- Disputed amounts or unapplied payments
- Different period-end cut-off practices across entities

## Reconciling Item Categorization

### Category 1: Timing Differences

Items that exist because of normal processing timing and will clear without action:

- **Outstanding checks:** Checks issued and recorded in GL, pending bank clearance
- **Deposits in transit:** Deposits made and recorded in GL, pending bank credit
- **In-transit transactions:** Items posted in one system but pending interface to the other
- **Pending approvals:** Transactions awaiting approval to post in one system

**Expected resolution:** These items should clear within the normal processing cycle (typically 1-5 business days). No adjusting entry needed.

### Category 2: Adjustments Required

Items that require a journal entry to correct:

- **Unrecorded bank charges:** Bank fees, wire charges, returned item fees
- **Unrecorded interest:** Interest income or expense from bank/lender
- **Recording errors:** Wrong amount, wrong account, duplicates
- **Missing entries:** Transactions in one system with no corresponding entry in the other
- **Classification errors:** Correctly recorded but in the wrong account

**Action:** Prepare adjusting journal entry to correct the GL or subledger.

### Category 3: Requires Investigation

Items that cannot be immediately explained:

- **Unidentified differences:** Variances with no obvious cause
- **Disputed items:** Amounts contested between parties
- **Aged outstanding items:** Items that have not cleared within expected timeframes
- **Recurring unexplained differences:** Same type of difference appearing each period

**Action:** Investigate root cause, document findings, escalate if unresolved.

## Aging Analysis for Outstanding Items

Track the age of reconciling items to identify stale items requiring escalation:

| Age Bucket | Status | Action |
|-----------|--------|--------|
| 0-30 days | Current | Monitor — within normal processing cycle |
| 31-60 days | Aging | Investigate — follow up on why item has not cleared |
| 61-90 days | Overdue | Escalate — notify supervisor, document investigation |
| 90+ days | Stale | Escalate to management — potential write-off or adjustment needed |

### Aging Report Format

| Item # | Description | Amount | Date Originated | Age (Days) | Category | Status | Owner |
|--------|-------------|--------|-----------------|------------|----------|--------|-------|
| 1      | [Detail]    | $X,XXX | [Date]          | XX         | [Type]   | [Status] | [Name] |

### Trending

Track reconciling item totals over time to identify growing balances:

- Compare total outstanding items to prior period
- Flag if total reconciling items exceed materiality threshold
- Flag if number of items is growing period over period
- Identify recurring items that appear every period (may indicate process issue)

## Escalation Thresholds

Define escalation triggers based on your organization's risk tolerance:

| Trigger | Threshold (Example) | Escalation |
|---------|---------------------|------------|
| Individual item amount | > $10,000 | Supervisor review |
| Individual item amount | > $50,000 | Controller review |
| Total reconciling items | > $100,000 | Controller review |
| Item age | > 60 days | Supervisor follow-up |
| Item age | > 90 days | Controller / management review |
| Unreconciled difference | Any amount | Cannot close — must resolve or document |
| Growing trend | 3+ consecutive periods | Process improvement investigation |

*Note: Set thresholds based on your organization's materiality level and risk appetite. The examples above are illustrative.*

## Reconciliation Best Practices

1. **Timeliness:** Complete reconciliations within the close calendar deadline (typically T+3 to T+5 business days after period end)
2. **Completeness:** Reconcile all balance sheet accounts on a defined frequency (monthly for material accounts, quarterly for immaterial)
3. **Documentation:** Every reconciliation should include preparer, reviewer, date, and clear explanation of all reconciling items
4. **Segregation:** The person who reconciles should not be the same person who processes transactions in that account
5. **Follow-through:** Track open items to resolution — do not just carry items forward indefinitely
6. **Root cause analysis:** For recurring reconciling items, investigate and fix the underlying process issue
7. **Standardization:** Use consistent templates and procedures across all accounts
8. **Retention:** Maintain reconciliations and supporting detail per your organization's document retention policy
