---
name: sox-testing
description: Generate SOX sample selections, testing workpapers, and control assessments. Use when planning quarterly or annual SOX 404 testing, pulling a sample for a control (revenue, P2P, ITGC, close), building a testing workpaper template, or evaluating and classifying a control deficiency.
argument-hint: "<control area> [period]"
---

# SOX Compliance Testing

> If you see unfamiliar placeholders or need to check which tools are connected, see [CONNECTORS.md](../../CONNECTORS.md).

**Important**: This command assists with SOX compliance workflows but does not provide audit or legal advice. All testing workpapers and assessments should be reviewed by qualified financial professionals before use in audit documentation.

Generate sample selections, create testing workpapers, document control assessments, and provide testing templates for SOX 404 internal controls over financial reporting.

## Usage

```
/sox <control-area> <period>
```

### Arguments

- `control-area` — The control area to test:
  - `revenue-recognition` — Revenue cycle controls (order-to-cash)
  - `procure-to-pay` or `p2p` — Procurement and AP controls (purchase-to-pay)
  - `payroll` — Payroll processing and compensation controls
  - `financial-close` — Period-end close and reporting controls
  - `treasury` — Cash management and treasury controls
  - `fixed-assets` — Capital asset lifecycle controls
  - `inventory` — Inventory valuation and management controls
  - `itgc` — IT general controls (access, change management, operations)
  - `entity-level` — Entity-level and monitoring controls
  - `journal-entries` — Journal entry processing controls
  - Any specific control ID or name
- `period` — The testing period (e.g., `2024-Q4`, `2024`, `2024-H2`)

## Workflow

### 1. Identify Controls to Test

Based on the control area, identify the key controls. Present the control matrix:

| Control # | Control Description | Type | Frequency | Key/Non-Key | Risk | Assertion |
|-----------|-------------------|------|-----------|-------------|------|-----------|
| [ID]      | [Description]     | Manual/Automated/IT-Dependent | Daily/Weekly/Monthly/Quarterly/Annual | Key | High/Medium/Low | [CEAVOP] |

**Control types:**
- **Automated:** System-enforced controls with no manual intervention
- **Manual:** Controls performed by personnel with judgment
- **IT-dependent manual:** Manual controls that rely on system-generated data

**Assertions (CEAVOP):**
- **C**ompleteness — All transactions are recorded
- **E**xistence/Occurrence — Transactions actually occurred
- **A**ccuracy — Amounts are correctly recorded
- **V**aluation — Assets/liabilities are properly valued
- **O**bligations/Rights — Entity has rights to assets, obligations for liabilities
- **P**resentation/Disclosure — Properly classified and disclosed

### 2. Determine Sample Size

Calculate sample sizes based on control frequency and risk:

| Control Frequency | Population Size (approx.) | Recommended Sample |
|------------------|--------------------------|-------------------|
| Annual           | 1                        | 1 (test the instance) |
| Quarterly        | 4                        | 2 |
| Monthly          | 12                       | 2-4 (based on risk) |
| Weekly           | 52                       | 5-15 (based on risk) |
| Daily            | ~250                     | 20-40 (based on risk) |
| Per-transaction  | Varies                   | 25-60 (based on risk and volume) |

Adjust for:
- **Risk level:** Higher risk controls require larger samples
- **Prior year results:** Controls with prior deficiencies need larger samples
- **Reliance:** Controls relied upon by external auditors may need larger samples

### 3. Generate Sample Selection

Select samples from the population using the appropriate method:

**Random selection** (default for transaction-level controls):
- Generate random numbers to select specific items from the population
- Ensure coverage across the full period

**Systematic selection** (for periodic controls):
- Select items at fixed intervals with a random start point
- Ensure representation across all sub-periods

**Targeted selection** (supplement to random, for risk-based testing):
- Select items with specific risk characteristics (high dollar, unusual, period-end)
- Document rationale for targeted selections

Present the sample:

```
SAMPLE SELECTION
Control: [Control ID] — [Description]
Period: [Testing period]
Population: [Count] items, $[Total value]
Sample size: [N] items
Selection method: [Random/Systematic/Targeted]

| Sample # | Transaction Date | Reference/ID | Amount | Selection Basis |
|----------|-----------------|--------------|--------|-----------------|
| 1        | [Date]          | [Ref]        | $X,XXX | Random          |
| 2        | [Date]          | [Ref]        | $X,XXX | Random          |
| ...      | ...             | ...          | ...    | ...             |
```

### 4. Create Testing Workpaper

Generate a testing template for each control:

```
SOX CONTROL TESTING WORKPAPER
==============================
Control #: [ID]
Control Description: [Full description of the control activity]
Control Owner: [Role/title — to be filled by tester]
Control Type: [Manual/Automated/IT-Dependent Manual]
Frequency: [How often the control operates]
Key Control: [Yes/No]
Relevant Assertion(s): [CEAVOP]
Testing Period: [Period]

TEST OBJECTIVE:
To determine whether [control description] operated effectively throughout the testing period.

TEST PROCEDURES:
1. [Step 1 — What to inspect, examine, or re-perform]
2. [Step 2 — What evidence to obtain]
3. [Step 3 — What to compare or verify]
4. [Step 4 — How to evaluate completeness of performance]
5. [Step 5 — How to assess timeliness of performance]

EXPECTED EVIDENCE:
- [Document type 1 — e.g., signed approval form]
- [Document type 2 — e.g., system screenshot showing review]
- [Document type 3 — e.g., reconciliation with preparer sign-off]

TEST RESULTS:

| Sample # | Ref | Procedure 1 | Procedure 2 | Procedure 3 | Result | Exception? | Notes |
|----------|-----|-------------|-------------|-------------|--------|------------|-------|
| 1        |     | Pass/Fail   | Pass/Fail   | Pass/Fail   | Pass/Fail | Y/N    |       |
| 2        |     | Pass/Fail   | Pass/Fail   | Pass/Fail   | Pass/Fail | Y/N    |       |

EXCEPTIONS NOTED:
| Sample # | Exception Description | Root Cause | Compensating Control | Impact |
|----------|----------------------|------------|---------------------|--------|
|          |                      |            |                     |        |

CONCLUSION:
[ ] Effective — Control operated effectively with no exceptions
[ ] Effective with exceptions — Control operated effectively; exceptions are isolated
[ ] Deficiency — Control did not operate effectively
[ ] Significant Deficiency — Deficiency is more than inconsequential
[ ] Material Weakness — Reasonable possibility of material misstatement not prevented/detected

Tested by: ________________  Date: ________
Reviewed by: _______________  Date: ________
```

### 5. Provide Common Control Templates

Based on the control area, provide pre-built test step templates:

**Revenue Recognition:**
- Verify sales order approval and authorization
- Confirm delivery/performance evidence
- Test revenue recognition timing against contract terms
- Verify pricing accuracy to contract/price list
- Test credit memo approval and validity

**Procure to Pay:**
- Verify purchase order approval and authorization limits
- Confirm three-way match (PO, receipt, invoice)
- Test vendor master data change controls
- Verify payment approval and segregation of duties
- Test duplicate payment prevention controls

**Financial Close:**
- Verify account reconciliation completeness and timeliness
- Test journal entry approval and segregation of duties
- Verify management review of financial statements
- Test consolidation and elimination entries
- Verify disclosure checklist completion

**ITGC:**
- Test user access provisioning and de-provisioning
- Verify privileged access reviews
- Test change management approval and testing
- Verify batch job monitoring and exception handling
- Test backup and recovery procedures

### 6. Document Control Assessment

Classify any identified deficiencies:

**Deficiency:** A control does not allow management or employees to prevent or detect misstatements on a timely basis. Consider:
- Likelihood of misstatement
- Magnitude of potential misstatement
- Whether compensating controls exist

**Significant Deficiency:** A deficiency (or combination) that is less severe than a material weakness but important enough to merit attention by those responsible for oversight.

**Material Weakness:** A deficiency (or combination) such that there is a reasonable possibility that a material misstatement will not be prevented or detected on a timely basis.

### 7. Output

Provide:
1. Control matrix for the selected area
2. Sample selections with methodology documentation
3. Testing workpaper templates with pre-populated test steps
4. Results documentation template
5. Deficiency evaluation framework (if exceptions are identified)
6. Suggested remediation actions for any noted deficiencies
