---
name: variance-analysis
description: Decompose financial variances into drivers with narrative explanations and waterfall analysis. Use when analyzing budget vs. actual, period-over-period changes, revenue or expense variances, or preparing variance commentary for leadership.
argument-hint: "<line item> <period> vs <comparison>"
---

# Variance Analysis

**Important**: This skill assists with variance analysis workflows but does not provide financial advice. All analyses should be reviewed by qualified financial professionals before use in reporting.

Techniques for decomposing variances, materiality thresholds, narrative generation, waterfall chart methodology, and budget vs actual vs forecast comparisons.

## Variance Decomposition Techniques

### Price / Volume Decomposition

The most fundamental variance decomposition. Used for revenue, cost of goods, and any metric that can be expressed as Price x Volume.

**Formula:**
```
Total Variance = Actual - Budget (or Prior)

Volume Effect  = (Actual Volume - Budget Volume) x Budget Price
Price Effect   = (Actual Price - Budget Price) x Actual Volume
Mix Effect     = Residual (interaction term), or allocated proportionally

Verification:  Volume Effect + Price Effect = Total Variance
               (when mix is embedded in the price/volume terms)
```

**Three-way decomposition (separating mix):**
```
Volume Effect = (Actual Volume - Budget Volume) x Budget Price x Budget Mix
Price Effect  = (Actual Price - Budget Price) x Budget Volume x Actual Mix
Mix Effect    = Budget Price x Budget Volume x (Actual Mix - Budget Mix)
```

**Example — Revenue variance:**
- Budget: 10,000 units at $50 = $500,000
- Actual: 11,000 units at $48 = $528,000
- Total variance: +$28,000 favorable
  - Volume effect: +1,000 units x $50 = +$50,000 (favorable — sold more units)
  - Price effect: -$2 x 11,000 units = -$22,000 (unfavorable — lower ASP)
  - Net: +$28,000

### Rate / Mix Decomposition

Used when analyzing blended rates across segments with different unit economics.

**Formula:**
```
Rate Effect = Sum of (Actual Volume_i x (Actual Rate_i - Budget Rate_i))
Mix Effect  = Sum of (Budget Rate_i x (Actual Volume_i - Expected Volume_i at Budget Mix))
```

**Example — Gross margin variance:**
- Product A: 60% margin, Product B: 40% margin
- Budget mix: 50% A, 50% B → Blended margin 50%
- Actual mix: 40% A, 60% B → Blended margin 48%
- Mix effect explains 2pp of margin compression

### Headcount / Compensation Decomposition

Used for analyzing payroll and people-cost variances.

```
Total Comp Variance = Actual Compensation - Budget Compensation

Decompose into:
1. Headcount variance    = (Actual HC - Budget HC) x Budget Avg Comp
2. Rate variance         = (Actual Avg Comp - Budget Avg Comp) x Budget HC
3. Mix variance          = Difference due to level/department mix shift
4. Timing variance       = Hiring earlier/later than planned (partial-period effect)
5. Attrition impact      = Savings from unplanned departures (partially offset by backfill costs)
```

### Spend Category Decomposition

Used for operating expense analysis when price/volume is not applicable.

```
Total OpEx Variance = Actual OpEx - Budget OpEx

Decompose by:
1. Headcount-driven costs    (salaries, benefits, payroll taxes, recruiting)
2. Volume-driven costs       (hosting, transaction fees, commissions, shipping)
3. Discretionary spend       (travel, events, professional services, marketing programs)
4. Contractual/fixed costs   (rent, insurance, software licenses, subscriptions)
5. One-time / non-recurring  (severance, legal settlements, write-offs, project costs)
6. Timing / phasing          (spend shifted between periods vs plan)
```

## Materiality Thresholds and Investigation Triggers

### Setting Thresholds

Materiality thresholds determine which variances require investigation and narrative explanation. Set thresholds based on:

1. **Financial statement materiality:** Typically 1-5% of a key benchmark (revenue, total assets, net income)
2. **Line item size:** Larger line items warrant lower percentage thresholds
3. **Volatility:** More volatile line items may need higher thresholds to avoid noise
4. **Management attention:** What level of variance would change a decision?

### Recommended Threshold Framework

| Comparison Type | Dollar Threshold | Percentage Threshold | Trigger |
|----------------|-----------------|---------------------|---------|
| Actual vs Budget | Organization-specific | 10% | Either exceeded |
| Actual vs Prior Period | Organization-specific | 15% | Either exceeded |
| Actual vs Forecast | Organization-specific | 5% | Either exceeded |
| Sequential (MoM) | Organization-specific | 20% | Either exceeded |

*Set dollar thresholds based on your organization's size. Common practice: 0.5%-1% of revenue for income statement items.*

### Investigation Priority

When multiple variances exceed thresholds, prioritize investigation by:

1. **Largest absolute dollar variance** — biggest P&L impact
2. **Largest percentage variance** — may indicate process issue or error
3. **Unexpected direction** — variance opposite to trend or expectation
4. **New variance** — item that was on track and is now off
5. **Cumulative/trending variance** — growing each period

## Narrative Generation for Variance Explanations

### Structure for Each Variance Narrative

```
[Line Item]: [Favorable/Unfavorable] variance of $[amount] ([percentage]%)
vs [comparison basis] for [period]

Driver: [Primary driver description]
[2-3 sentences explaining the business reason for the variance, with specific
quantification of contributing factors]

Outlook: [One-time / Expected to continue / Improving / Deteriorating]
Action: [None required / Monitor / Investigate further / Update forecast]
```

### Narrative Quality Checklist

Good variance narratives should be:

- [ ] **Specific:** Names the actual driver, not just "higher than expected"
- [ ] **Quantified:** Includes dollar and percentage impact of each driver
- [ ] **Causal:** Explains WHY it happened, not just WHAT happened
- [ ] **Forward-looking:** States whether the variance is expected to continue
- [ ] **Actionable:** Identifies any required follow-up or decision
- [ ] **Concise:** 2-4 sentences, not a paragraph of filler

### Common Narrative Anti-Patterns to Avoid

- "Revenue was higher than budget due to higher revenue" (circular — no actual explanation)
- "Expenses were elevated this period" (vague — which expenses? why?)
- "Timing" without specifying what was early/late and when it will normalize
- "One-time" without explaining what the item was
- "Various small items" for a material variance (must decompose further)
- Focusing only on the largest driver and ignoring offsetting items

## Waterfall Chart Methodology

### Concept

A waterfall (or bridge) chart shows how you get from one value to another through a series of positive and negative contributors. Used to visualize variance decomposition.

### Data Structure

```
Starting value:  [Base/Budget/Prior period amount]
Drivers:         [List of contributing factors with signed amounts]
Ending value:    [Actual/Current period amount]

Verification:    Starting value + Sum of all drivers = Ending value
```

### Text-Based Waterfall Format

When a charting tool is not available, present as a text waterfall:

```
WATERFALL: Revenue — Q4 Actual vs Q4 Budget

Q4 Budget Revenue                                    $10,000K
  |
  |--[+] Volume growth (new customers)               +$800K
  |--[+] Expansion revenue (existing customers)      +$400K
  |--[-] Price reductions / discounting               -$200K
  |--[-] Churn / contraction                          -$350K
  |--[+] FX tailwind                                  +$50K
  |--[-] Timing (deals slipped to Q1)                 -$150K
  |
Q4 Actual Revenue                                    $10,550K

Net Variance: +$550K (+5.5% favorable)
```

### Bridge Reconciliation Table

Complement the waterfall with a reconciliation table:

| Driver | Amount | % of Variance | Cumulative |
|--------|--------|---------------|------------|
| Volume growth | +$800K | 145% | +$800K |
| Expansion revenue | +$400K | 73% | +$1,200K |
| Price reductions | -$200K | -36% | +$1,000K |
| Churn / contraction | -$350K | -64% | +$650K |
| FX tailwind | +$50K | 9% | +$700K |
| Timing (deal slippage) | -$150K | -27% | +$550K |
| **Total variance** | **+$550K** | **100%** | |

*Note: Percentages can exceed 100% for individual drivers when there are offsetting items.*

### Waterfall Best Practices

1. Order drivers from largest positive to largest negative (or in logical business sequence)
2. Keep to 5-8 drivers maximum — aggregate smaller items into "Other"
3. Verify the waterfall reconciles (start + drivers = end)
4. Color-code: green for favorable, red for unfavorable (in visual charts)
5. Label each bar with both the amount and a brief description
6. Include a "Total Variance" summary bar

## Budget vs Actual vs Forecast Comparisons

### Three-Way Comparison Framework

| Metric | Budget | Forecast | Actual | Bud Var ($) | Bud Var (%) | Fcast Var ($) | Fcast Var (%) |
|--------|--------|----------|--------|-------------|-------------|---------------|---------------|
| Revenue | $X | $X | $X | $X | X% | $X | X% |
| COGS | $X | $X | $X | $X | X% | $X | X% |
| Gross Profit | $X | $X | $X | $X | X% | $X | X% |

### When to Use Each Comparison

- **Actual vs Budget:** Annual performance measurement, compensation decisions, board reporting. Budget is set at the beginning of the year and typically not changed.
- **Actual vs Forecast:** Operational management, identifying emerging issues. Forecast is updated periodically (monthly or quarterly) to reflect current expectations.
- **Forecast vs Budget:** Understanding how expectations have changed since planning. Useful for identifying planning accuracy issues.
- **Actual vs Prior Period:** Trend analysis, sequential performance. Useful when budget is not meaningful (new business lines, post-acquisition).
- **Actual vs Prior Year:** Year-over-year growth analysis, seasonality-adjusted comparison.

### Forecast Accuracy Analysis

Track how accurate forecasts are over time to improve planning:

```
Forecast Accuracy = 1 - |Actual - Forecast| / |Actual|

MAPE (Mean Absolute Percentage Error) = Average of |Actual - Forecast| / |Actual| across periods
```

| Period | Forecast | Actual | Variance | Accuracy |
|--------|----------|--------|----------|----------|
| Jan    | $X       | $X     | $X (X%)  | XX%      |
| Feb    | $X       | $X     | $X (X%)  | XX%      |
| ...    | ...      | ...    | ...      | ...      |
| **Avg**|          |        | **MAPE** | **XX%**  |

### Variance Trending

Track how variances evolve over the year to identify systematic bias:

- **Consistently favorable:** Budget may be too conservative (sandbagging)
- **Consistently unfavorable:** Budget may be too aggressive or execution issues
- **Growing unfavorable:** Deteriorating performance or unrealistic targets
- **Shrinking variance:** Forecast accuracy improving through the year (normal pattern)
- **Volatile:** Unpredictable business or poor forecasting methodology
